# Work with Claude Tag
Source: https://claude.com/docs/claude-tag/overview

Claude Tag puts Claude in your Slack channels with admin-governed access. See what to hand it, how setup works, and where to start as an admin or end user.

Tag @Claude in. Get results back in the thread.Anyone in a Slack channel can tag Claude into a problem and hand it work: reproduce a bug and open a pull request, turn a decision thread into a doc, assemble the state of a project. It posts a checklist in the thread as it goes, and the whole exchange stays visible to the channel.

[I'm setting it up →](/docs/claude-tag/admins/setup-overview)
[Use it in your channel ↓](#put-claude-tag-to-work)

\# platform-eng
38 members



Dana2:14 PMcheckout has felt slow all morning — anyone else seeing it?



Leo2:15 PMsame. @Claude can you investigate? Compare latency against this morning's deploy and find what's causing it.

![](https://mintcdn.com/claude-ai/5JFKyLlO7sHMMf5J/images/claude-tag/logo/clay-spark.svg?fit=max\&auto=format\&n=5JFKyLlO7sHMMf5J\&q=85\&s=032101c39ca3b1af9f72fc4af8e60d12)

ClaudeAPP2:15 PMOn it. I'll compare latency before and after the deploy, track down the cause, and report back here.

Done: Pulled p99 latency from Datadog
Done: Diffed deploy 4f2c1 against main
Done: Reproduced the slow query locally
In progress: Opening a pull request with the fix…

## Plans that include Claude Tag

[Claude Tag](https://claude.com/product/tag) is available on Team and Enterprise plans, on Anthropic's first-party service. It isn't available on individual plans (Free, Pro, Max, or Ultra), or for third-party deployments. To use it, your organization pairs its Slack workspace with its Claude organization; see [the setup overview](/docs/claude-tag/admins/setup-overview) for the full prerequisites.

If you're choosing between Claude products for Slack-shaped work, [how Claude Tag differs from Cowork and Claude Code](/docs/claude-tag/concepts/how-it-works#how-claude-tag-differs-from-cowork-and-claude-code) compares them directly: team work in shared channels is Claude Tag; personal work on your own files is Cowork or Claude Code.

### Who needs a Claude seat

Slack users don't each need a Claude seat to work with Claude in channels.

* **In channels**: by default, anyone in the paired Slack workspace can tag `@Claude` in a channel, and an Owner can [restrict who can use Claude](/docs/claude-tag/admins/restrict-access#restrict-who-can-use-claude) to people in your Claude organization or, on Enterprise, to specific roles. Channel work bills by usage to your organization's usage balance, under a [spend limit](/docs/claude-tag/admins/set-spend-limit) an Owner sets.
* **In group DMs**: the same restriction on who can use Claude applies, and the work bills to your organization's usage balance. See [Group DMs](/docs/claude-tag/admins/restrict-access#group-dms).
* **In one-to-one DMs**: a DM from a member who has connected a Claude account runs on that account and bills to that person's seat. For the DM to work, that person needs either a seat that includes Claude Code or, on the Enterprise plan, Cowork access on a **Standard** seat or a usage-based **Chat** seat. A [DM from a member who hasn't connected a Claude account](/docs/claude-tag/admins/restrict-access#direct-messages-from-members-without-a-claude-account) can bill to your organization for a limited time.

## Where Claude Tag runs

Claude Tag works in Slack. You interact with it by writing in a Slack channel, thread, or direct message, and it replies there. Mention `@Claude` in a channel to guarantee it picks the message up.

When Claude works on a task, it runs in an ephemeral sandbox, not on your computer. The sandbox is created when a conversation starts, holds any code or files Claude is working with, and is discarded when the conversation goes idle. See [how Claude Tag works](/docs/claude-tag/concepts/how-it-works) for the full lifecycle.

You extend what Claude can reach, like your repositories, ticketing systems, data warehouses, and custom tools, through [Claude Tag connectors](/docs/claude-tag/admins/add-connections), [plugins, and skills](/docs/claude-tag/admins/customize). An Owner or a [Claude Tag admin](/docs/claude-tag/admins/restrict-access#delegate-claude-tag-administration) configures these for all of Slack, for one workspace, or for one channel. Members' own claude.ai connectors are separate from that configuration; Claude can use them in a channel for the member's own requests, as [personal connectors in channels](/docs/claude-tag/concepts/personal-connectors) describes.

For administrators
Set up Claude Tag

![](https://mintcdn.com/claude-ai/5JFKyLlO7sHMMf5J/images/claude-tag/illustrations/Hand-Key.svg?fit=max\&auto=format\&n=5JFKyLlO7sHMMf5J\&q=85\&s=1b7a9675728f971bc7a4663c7f1ea599)

[Open](/docs/claude-tag/admins/setup-overview)

[Where do I start?
Pair your Slack workspace, launch, and test that it works](/docs/claude-tag/admins/setup-overview)

[What can Claude Tag access?
How admins set access per channel, and where credentials are stored](/docs/claude-tag/concepts/agent-identity)

[How do I connect each service?
Credential types, allowed hosts, and what each connection lets Claude reach](/docs/claude-tag/admins/add-connections)

For end users
Put Claude Tag to work

![](https://mintcdn.com/claude-ai/5JFKyLlO7sHMMf5J/images/claude-tag/illustrations/Hand-NodePair.svg?fit=max\&auto=format\&n=5JFKyLlO7sHMMf5J\&q=85\&s=c64df4c6d27a6da752aa32c9e0622781)

[Open](#put-claude-tag-to-work)

[How do I hand Claude Tag a task?
Mention Claude in any channel it's in, with nothing to install](/docs/claude-tag/users/getting-started)

[What is Claude Tag good at?
Use cases for coding, data, incidents, and go-to-market](/docs/claude-tag/users/use-cases)

[How do I get good results?
Good habits for scoping and reviewing work](/docs/claude-tag/users/good-habits)

[What does Claude Tag remember?
Channel memory, what's shared across the workspace, and who can see what](/docs/claude-tag/users/memory)

[Can Claude Tag run tasks on a schedule?
Scheduled jobs, channel watching, and triggers](/docs/claude-tag/users/proactivity)

## Billing and spend limits

Adding Claude to Slack doesn't add a per-seat charge. Channel, thread, and group DM work is billed by usage instead: it draws from a **usage balance**, an amount in your organization's billing currency that an Owner funds. A [spend limit](/docs/claude-tag/admins/set-spend-limit) caps how much of that balance Claude Tag can use each billing period.

One-to-one direct messages from members who have connected a Claude account don't draw from this balance. Such a DM runs on the sender's own claude.ai account and follows that seat's usual usage limits, so the organization spend limit doesn't apply to it. A [DM from a member who hasn't connected a Claude account](/docs/claude-tag/admins/restrict-access#direct-messages-from-members-without-a-claude-account) can draw from this balance.

To learn what your team's usage costs, run a pilot with a spend limit set and watch the per-channel breakdown on the [usage page in your admin settings](https://claude.ai/admin-settings/usage/claude-tag). [Set a spend limit](/docs/claude-tag/admins/set-spend-limit) covers how to fund the balance on each plan, set the limit, and what happens when usage reaches it.

For end users

## Put Claude Tag to work

If Claude Tag is in your channel, you can use it now. (If it isn't there yet, an Owner in your Claude organization runs setup: see [Set up Claude Tag](/docs/claude-tag/admins/setup-overview).) Anyone in the channel can hand it work, and channel work bills to the organization, not to you.

What it can reach starts with the channel you're in. The fastest way to find out is to ask it: `@Claude what can you access from this channel?` Or, if you're signed in to your Claude organization, click **Configure** in the footer of a Claude reply in the channel to see its [connections](/docs/claude-tag/concepts/glossary#connection), the external services an admin has connected for that channel. Replies in org-shared channels have no Configure link.

For your own requests, Claude can also [use the connectors on your claude.ai account](/docs/claude-tag/concepts/personal-connectors), after you allow it.

In a one-to-one DM, Claude runs on your own claude.ai account instead of a channel's setup. An Owner can turn off DMs for the whole organization; see [Allow or disable direct messages](/docs/claude-tag/admins/restrict-access#allow-or-disable-direct-messages).

### Common uses

Each link opens a guide with the prompts to paste and the connections the task needs.

* [Watch monitors and alerts](/docs/claude-tag/users/use-cases/watch-monitors): scheduled dashboard checks, and alerts investigated as they arrive. Needs a monitoring connection like Datadog, Sentry, or PagerDuty.
* [Triage requests](/docs/claude-tag/users/use-cases/triage-requests): an intake channel where Claude answers what it can, flags duplicates, and routes the rest. Works on Slack content alone.
* [Find answers in your docs](/docs/claude-tag/users/use-cases/find-answers): policy and runbook questions answered with the source. Needs a docs connection like Google Drive, Notion, or Confluence.
* [Answer data questions](/docs/claude-tag/users/use-cases/answer-data-questions): a plain-language question becomes a warehouse query and a chart. Needs a data warehouse connection.
* [Track projects and chase approvals](/docs/claude-tag/users/use-cases/track-projects): standing status digests and follow-ups that run until an approval lands
* [Turn threads into docs and tickets](/docs/claude-tag/users/use-cases/create-artifacts): a settled discussion becomes the decision doc, the customer reply, or the filed tickets
* [Fix bugs](/docs/claude-tag/users/use-cases/fix-bugs): a bug reported in the channel comes back as a draft pull request. Needs GitHub.
* [Work from your own channel](/docs/claude-tag/users/use-cases/your-own-channel): scratch questions, digests of channels you don't follow, and follow-ups on what you said you'd do

[Get started](/docs/claude-tag/users/getting-started) covers your first message, what you see while Claude works, and how to shape Claude's behavior in your channel.

For administrators

## Set Claude Tag up once for everyone

You set up Claude Tag once, at [`claude.ai/admin-settings/claude-tag`](https://claude.ai/admin-settings/claude-tag), and you must be an Owner in your Claude organization to do it. The setup page at that URL walks you through it:

* **Pair your Slack workspace**: send `@Claude connect` in Slack to get a pairing code, then enter it on the setup page.
* **Set a monthly spend limit, add Claude to channels, and launch**.

Once you launch, everyone in a channel Claude is in can use Claude Tag immediately, with no per-user setup.

Claude Tag starts with no access of its own to your external systems. After you launch, you connect the services Claude will work in, such as your issue tracker or data warehouse, and grant repositories to the Claude GitHub App. Members can also let Claude use their own [personal connectors](/docs/claude-tag/concepts/personal-connectors) for their requests.

[Set up Claude Tag](/docs/claude-tag/admins/setup-overview) walks through setup and connecting tools, with what to have ready, what each choice means, and how to verify Claude Tag works once you launch.

Security review
[Security and data handling](/docs/claude-tag/concepts/security-and-data)

The security model, what admins can and can't restrict, audit trails, and network requirements.

## Where to start with Claude Tag

> [card] [Set up Claude Tag](/docs/claude-tag/admins/setup-overview)
>
> Admins: pair your Slack workspace and launch

> [card] [Hand Claude Tag your first task](/docs/claude-tag/users/getting-started)
>
> It's already in your channel: send your first message

> [card] [How Claude Tag works](/docs/claude-tag/concepts/how-it-works)
>
> The session model, what it can read, and how memory follows places

> [card] [Use case library](/docs/claude-tag/users/use-cases)
>
> Prompts to paste, by team and connection